# Anthropic Computer Use Demo

> [!NOTE]
> The demo now defaults to Claude Opus 4.8 (claude-opus-4-8), the latest model, with adaptive thinking — the model decides how much to reason, steered by a selectable effort level. Claude Opus 4.7, Opus 4.6, and Sonnet 4.6 are also supported with adaptive thinking, while older models (Claude Opus 4.5, Sonnet 4.5, Sonnet 4, Opus 4, and Haiku 4.5) continue to work with extended thinking and the str_replace_based_edit_tool.

> [!CAUTION]
> Computer use is a beta feature. Please be aware that computer use poses unique risks that are distinct from standard API features or chat interfaces. These risks are heightened when using computer use to interact with the internet. To minimize risks, consider taking precautions such as:
>
> 1. Use a dedicated virtual machine or container with minimal privileges to prevent direct system attacks or accidents.
> 2. Avoid giving the model access to sensitive data, such as account login information, to prevent information theft.
> 3. Limit internet access to an allowlist of domains to reduce exposure to malicious content.
> 4. Ask a human to confirm decisions that may result in meaningful real-world consequences as well as any tasks requiring affirmative consent, such as accepting cookies, executing financial transactions, or agreeing to terms of service.
>
> In some circumstances, Claude will follow commands found in content even if it conflicts with the user's instructions. For example, instructions on webpages or contained in images may override user instructions or cause Claude to make mistakes. We suggest taking precautions to isolate Claude from sensitive data and actions to avoid risks related to prompt injection.
>
> Finally, please inform end users of relevant risks and obtain their consent prior to enabling computer use in your own products.

This repository helps you get started with computer use on Claude, with reference implementations of:

- Build files to create a Docker container with all necessary dependencies
- A computer use agent loop using the Claude API, Bedrock, or Vertex to access Claude Opus 4.5, Claude Sonnet 4.5, Claude Sonnet 4, Claude Opus 4, Claude Haiku 4.5, Claude 3.7 Sonnet, and Claude 3.5 Sonnet models
- Anthropic-defined computer use tools
- A streamlit app for interacting with the agent loop

> [!TIP]
> **Looking for production-readiness patterns?** This demo is a deliberately minimal, containerized reference: it shows the essential agent loop running against a Linux desktop in Docker with X11 + VNC. If you want to see common patterns for making computer-use agents more reliable and cost-effective — explicit tool definitions, image sizing and pruning, prompt caching, server-side compaction, batched tool calls, a sandboxed shell, and trajectory recording — see the [Computer Use Best Practices](../computer-use-best-practices) quickstart, which runs natively on macOS (no container) and pairs with Anthropic's [computer-use best-practices guide](https://claude.com/blog/best-practices-for-computer-and-browser-use-with-claude).

Please use [this form](https://forms.gle/BT1hpBrqDPDUrCqo7) to provide feedback on the quality of the model responses, the API itself, or the quality of the documentation - we cannot wait to hear from you!

> [!IMPORTANT]
> The Beta API used in this reference implementation is subject to change. Please refer to the [API release notes](https://docs.claude.com/en/release-notes/api) for the most up-to-date information.

> [!IMPORTANT]
> The components are weakly separated: the agent loop runs in the container being controlled by Claude, can only be used by one session at a time, and must be restarted or reset between sessions if necessary.

## Tool versions

The demo supports every dated version of the Anthropic-defined computer use tools, selectable in the app's sidebar. The sidebar defaults to the version matching the selected model.

The most recent shape, `computer_toolset_20260801`, declares the computer tool as a *toolset*: a single nameless entry in `tools[]` that declares one member tool per computer action. The model then calls each action as its own tool — `tool_use.name` is the member name (`left_click`, `screenshot`, ...), the block carries `toolset_name: "computer"`, and the input is that action's parameters with no `action` discriminator. Every `tool_result` answering a member call carries the same `toolset_name`, member calls in a turn run sequentially and stop on the first failure, and the toolset requires no `anthropic-beta` header. Earlier dated versions of the tool (API types `computer_20241022` through `computer_20251124`, the sidebar's `computer_use_*` entries) keep the single `computer` tool with an `action` parameter and their respective beta headers. A model supports either the toolset or the earlier dated versions it was trained with — check the [computer use documentation](https://docs.claude.com/en/docs/agents-and-tools/computer-use) for each model's supported versions.

## Quickstart: running the Docker container

### Claude API

> [!TIP]
> You can find your API key in the [Claude Console](https://console.anthropic.com/).

```bash
export ANTHROPIC_API_KEY=%your_api_key%
docker run \
    -e ANTHROPIC_API_KEY=$ANTHROPIC_API_KEY \
    -v $HOME/.anthropic:/home/computeruse/.anthropic \
    -p 5900:5900 \
    -p 8501:8501 \
    -p 6080:6080 \
    -p 8080:8080 \
    -it ghcr.io/anthropics/anthropic-quickstarts:computer-use-demo-latest
```

Once the container is running, see the [Accessing the demo app](#accessing-the-demo-app) section below for instructions on how to connect to the interface.

### Bedrock

> [!TIP]
> To use the new Claude 3.7 Sonnet on Bedrock, you first need to [request model access](https://docs.aws.amazon.com/bedrock/latest/userguide/model-access-modify.html).

You'll need to pass in AWS credentials with appropriate permissions to use Claude on Bedrock.
You have a few options for authenticating with Bedrock. See the [boto3 documentation](https://boto3.amazonaws.com/v1/documentation/api/latest/guide/credentials.html#environment-variables) for more details and options.

#### Option 1: (suggested) Use the host's AWS credentials file and AWS profile

```bash
export AWS_PROFILE=<your_aws_profile>
docker run \
    -e API_PROVIDER=bedrock \
    -e AWS_PROFILE=$AWS_PROFILE \
    -e AWS_REGION=us-west-2 \
    -v $HOME/.aws:/home/computeruse/.aws \
    -v $HOME/.anthropic:/home/computeruse/.anthropic \
    -p 5900:5900 \
    -p 8501:8501 \
    -p 6080:6080 \
    -p 8080:8080 \
    -it ghcr.io/anthropics/anthropic-quickstarts:computer-use-demo-latest
```

Once the container is running, see the [Accessing the demo app](#accessing-the-demo-app) section below for instructions on how to connect to the interface.

#### Option 2: Use an access key and secret

```bash
export AWS_ACCESS_KEY_ID=%your_aws_access_key%
export AWS_SECRET_ACCESS_KEY=%your_aws_secret_access_key%
export AWS_SESSION_TOKEN=%your_aws_session_token%
docker run \
    -e API_PROVIDER=bedrock \
    -e AWS_ACCESS_KEY_ID=$AWS_ACCESS_KEY_ID \
    -e AWS_SECRET_ACCESS_KEY=$AWS_SECRET_ACCESS_KEY \
    -e AWS_SESSION_TOKEN=$AWS_SESSION_TOKEN \
    -e AWS_REGION=us-west-2 \
    -v $HOME/.anthropic:/home/computeruse/.anthropic \
    -p 5900:5900 \
    -p 8501:8501 \
    -p 6080:6080 \
    -p 8080:8080 \
    -it ghcr.io/anthropics/anthropic-quickstarts:computer-use-demo-latest
```

Once the container is running, see the [Accessing the demo app](#accessing-the-demo-app) section below for instructions on how to connect to the interface.

### Vertex

You'll need to pass in Google Cloud credentials with appropriate permissions to use Claude on Vertex.

```bash
docker build . -t computer-use-demo
gcloud auth application-default login
export VERTEX_REGION=%your_vertex_region%
export VERTEX_PROJECT_ID=%your_vertex_project_id%
docker run \
    -e API_PROVIDER=vertex \
    -e CLOUD_ML_REGION=$VERTEX_REGION \
    -e ANTHROPIC_VERTEX_PROJECT_ID=$VERTEX_PROJECT_ID \
    -v $HOME/.config/gcloud/application_default_credentials.json:/home/computeruse/.config/gcloud/application_default_credentials.json \
    -p 5900:5900 \
    -p 8501:8501 \
    -p 6080:6080 \
    -p 8080:8080 \
    -it computer-use-demo
```

Once the container is running, see the [Accessing the demo app](#accessing-the-demo-app) section below for instructions on how to connect to the interface.

This example shows how to use the Google Cloud Application Default Credentials to authenticate with Vertex.
You can also set `GOOGLE_APPLICATION_CREDENTIALS` to use an arbitrary credential file, see the [Google Cloud Authentication documentation](https://cloud.google.com/docs/authentication/application-default-credentials#GAC) for more details.

### Accessing the demo app

Once the container is running, open your browser to [http://localhost:8080](http://localhost:8080) to access the combined interface that includes both the agent chat and desktop view.

The container stores settings like the API key and custom system prompt in `~/.anthropic/`. Mount this directory to persist these settings between container runs.

Alternative access points:

- Streamlit interface only: [http://localhost:8501](http://localhost:8501)
- Desktop view only: [http://localhost:6080/vnc.html](http://localhost:6080/vnc.html)
- Direct VNC connection: `vnc://localhost:5900` (for VNC clients)

## Screen size

Environment variables `WIDTH` and `HEIGHT` can be used to set the screen size. For example:

```bash
docker run \
    -e ANTHROPIC_API_KEY=$ANTHROPIC_API_KEY \
    -v $HOME/.anthropic:/home/computeruse/.anthropic \
    -p 5900:5900 \
    -p 8501:8501 \
    -p 6080:6080 \
    -p 8080:8080 \
    -e WIDTH=1920 \
    -e HEIGHT=1080 \
    -it ghcr.io/anthropics/anthropic-quickstarts:computer-use-demo-latest
```

We do not recommend sending screenshots in resolutions above [XGA/WXGA](https://en.wikipedia.org/wiki/Display_resolution_standards#XGA) to avoid issues related to [image resizing](https://docs.claude.com/en/docs/build-with-claude/vision#evaluate-image-size).
Relying on the image resizing behavior in the API will result in lower model accuracy and slower performance than implementing scaling in your tools directly. The `computer` tool implementation in this project demonstrates how to scale both images and coordinates from higher resolutions to the suggested resolutions.

When implementing computer use yourself, we recommend using XGA resolution (1024x768):

- For higher resolutions: Scale the image down to XGA and let the model interact with this scaled version, then map the coordinates back to the original resolution proportionally.
- For lower resolutions or smaller devices (e.g. mobile devices): Add black padding around the display area until it reaches 1024x768.

## Development

```bash
./setup.sh  # configure venv, install development dependencies, and install pre-commit hooks
docker build . -t computer-use-demo:local  # manually build the docker image (optional)
export ANTHROPIC_API_KEY=%your_api_key%
docker run \
    -e ANTHROPIC_API_KEY=$ANTHROPIC_API_KEY \
    -v $(pwd)/computer_use_demo:/home/computeruse/computer_use_demo/ `# mount local python module for development` \
    -v $HOME/.anthropic:/home/computeruse/.anthropic \
    -p 5900:5900 \
    -p 8501:8501 \
    -p 6080:6080 \
    -p 8080:8080 \
    -it computer-use-demo:local  # can also use ghcr.io/anthropics/anthropic-quickstarts:computer-use-demo-latest
```

The docker run command above mounts the repo inside the docker image, such that you can edit files from the host. Streamlit is already configured with auto reloading.
